---
title: Include chat and session tags in a report
url: https://platform.claude.com/docs/en/manage-claude/usage-cost-analytics-api/projects-and-project-tags/chat-and-session-tags
description: Report Claude Enterprise usage and cost by tag, such as a cost code, across projects, chats, and sessions.
featureMetadata:
  status: beta
  betaHeader: analytics-usage-cost-2026-08-24
---

Chat and session tags label work outside claude.ai projects, in chats and in Claude Code and Cowork sessions. A [Usage and Cost Analytics API](https://platform.claude.com/docs/en/manage-claude/usage-cost-analytics-api) report can count that work along with your projects. These reports are in beta for eligible Claude Enterprise organizations.

## When to use chat and session tags

Use chat and session tags when you:

* Charge costs back to departments or clients, and some of their work isn’t in a project
* Want to find out who has usage that isn’t assigned to a department

To count only project tags, use a [report by project tag](https://platform.claude.com/docs/en/manage-claude/usage-cost-analytics-api/projects-and-project-tags).

## How chat and session tags work

A project has the tag `cost_code` set to `CC-4410` and costs $200 USD. A chat outside it has the same tag and costs $50 USD. With chat and session tags, the total for `CC-4410` is $250 USD. A report by project tag shows $200 USD and lists the rest with no value.

Usage in a project counts toward the project’s value. Usage outside a project counts toward the value on its chat or session.

## Before you begin

You need the following:

* **Access, a tag key, and an Analytics API key:** Complete the [prerequisites for a report by project tag](https://platform.claude.com/docs/en/manage-claude/usage-cost-analytics-api/projects-and-project-tags#before-you-begin). Tagged projects are optional.
* **A tag that members can add to chats and sessions:** On the [tags page](https://claude.ai/admin-settings/tags) in claude.ai, an owner sets the tag’s **Chats and sessions** setting to **Optional** or **Required**.

Members can then [tag a chat or session](https://support.claude.com/en/articles/18251257-track-spend-by-cost-code-with-project-tags) that isn’t in a project.

## Get a month’s cost by tag

Group by `tags.claude_apps[cost_code]` to get December’s cost for each `cost_code` value across projects, chats, and sessions. Put your own tag key in place of `cost_code` wherever it appears. Keep `claude_apps` as written. Set `ANTHROPIC_API_KEY` to your Analytics API key.

<CodeGroup>
  ```bash cURL
  curl -g "https://api.anthropic.com/v1/organizations/analytics/cost?\
  starting_at=2026-12-01T00:00:00Z&\
  ending_at=2027-01-01T00:00:00Z&\
  group_by[]=tags.claude_apps[cost_code]&\
  limit=1000" \
    -H "anthropic-version: 2026-10-21" \
    -H "anthropic-beta: analytics-usage-cost-2026-08-24" \
    -H "x-api-key: $ANTHROPIC_API_KEY"
  ```

  ```bash CLI
  ant beta:organization:analytics:cost list \
    --starting-at 2026-12-01T00:00:00Z \
    --ending-at 2027-01-01T00:00:00Z \
    --group-by 'tags.claude_apps[cost_code]' \
    --limit 1000
  ```

  ```python Python
  client = anthropic.Anthropic()

  rows = client.beta.organization.analytics.cost.list(
      starting_at="2026-12-01T00:00:00Z",
      ending_at="2027-01-01T00:00:00Z",
      group_by=["tags.claude_apps[cost_code]"],
      limit=1000,
  )

  for row in rows:
      tags = row.group.tags or {}
      cost_code = tags.get("claude_apps", {}).get("cost_code")
      print(f"{cost_code}: {row.cost.amount} cents")
  ```

  ```typescript TypeScript
  const client = new Anthropic();

  const rows = await client.beta.organization.analytics.cost.list({
    starting_at: "2026-12-01T00:00:00Z",
    ending_at: "2027-01-01T00:00:00Z",
    group_by: ["tags.claude_apps[cost_code]"],
    limit: 1000
  });

  for await (const row of rows) {
    const costCode = row.group.tags?.claude_apps?.cost_code;
    console.log(`${costCode}: ${row.cost.amount} cents`);
  }
  ```

  ```csharp C#
  AnthropicClient client = new();

  var page = await client.Beta.Organization.Analytics.Cost.List(
      new()
      {
          StartingAt = DateTimeOffset.Parse("2026-12-01T00:00:00Z"),
          EndingAt = DateTimeOffset.Parse("2027-01-01T00:00:00Z"),
          GroupBy = ["tags.claude_apps[cost_code]"],
          Limit = 1000,
      }
  );

  await foreach (var row in page.Paginate())
  {
      var costCode = row.Group.Tags?.GetValueOrDefault("claude_apps")?.GetValueOrDefault("cost_code");
      // The row with no tag value prints a blank cost code
      Console.WriteLine($"{costCode}: {row.Cost.Amount} cents");
  }
  ```

  ```go Go
  client := anthropic.NewClient()

  rows := client.Beta.Organization.Analytics.Cost.ListAutoPaging(
  	context.Background(),
  	anthropic.BetaOrganizationAnalyticsCostListParams{
  		StartingAt: time.Date(2026, time.December, 1, 0, 0, 0, 0, time.UTC),
  		EndingAt:   anthropic.Time(time.Date(2027, time.January, 1, 0, 0, 0, 0, time.UTC)),
  		GroupBy:    []anthropic.BetaAnalyticsCostGroupBy{"tags.claude_apps[cost_code]"},
  		Limit:      anthropic.Int(1000),
  	},
  )

  for rows.Next() {
  	row := rows.Current()
  	costCode := row.Group.Tags["claude_apps"]["cost_code"]
  	// The row with no tag value prints a blank cost code
  	fmt.Printf("%s: %s cents\n", costCode, row.Cost.Amount)
  }
  if err := rows.Err(); err != nil {
  	log.Fatal(err)
  }
  ```

  ```java Java
  import com.anthropic.models.beta.organization.analytics.cost.CostListParams;
  import java.time.OffsetDateTime;
  import java.util.Map;

  void main() {
      AnthropicClient client = AnthropicOkHttpClient.fromEnv();

      var params = CostListParams.builder()
          .startingAt(OffsetDateTime.parse("2026-12-01T00:00:00Z"))
          .endingAt(OffsetDateTime.parse("2027-01-01T00:00:00Z"))
          .addGroupBy("tags.claude_apps[cost_code]")
          .limit(1000)
          .build();
      var rows = client.beta().organization().analytics().cost().list(params);

      for (var row : rows.autoPager()) {
          var costCode = row.group().tags()
              .map(tags -> tags._additionalProperties().get("claude_apps"))
              .map(values -> values.convert(Map.class))
              .map(values -> values.get("cost_code"))
              .orElse(null);
          IO.println(costCode + ": " + row.cost().amount() + " cents");
      }
  }
  ```

  ```php PHP
  $client = new Client();

  $rows = $client->beta->organization->analytics->cost->list(
      startingAt: new \DateTimeImmutable('2026-12-01T00:00:00Z'),
      endingAt: new \DateTimeImmutable('2027-01-01T00:00:00Z'),
      groupBy: ['tags.claude_apps[cost_code]'],
      limit: 1000,
  );

  foreach ($rows->pagingEachItem() as $row) {
      $costCode = $row->group->tags['claude_apps']['cost_code'] ?? null;
      // The row with no tag value prints a blank cost code
      echo "{$costCode}: {$row->cost->amount} cents\n";
  }
  ```

  ```ruby Ruby
  client = Anthropic::Client.new

  page = client.beta.organization.analytics.cost.list(
    starting_at: Time.utc(2026, 12, 1),
    ending_at: Time.utc(2027, 1, 1),
    group_by: ["tags.claude_apps[cost_code]"],
    limit: 1000
  )

  page.auto_paging_each do |row|
    cost_code = row.group.tags&.dig(:claude_apps, :cost_code)
    # The row with no tag value prints a blank cost code
    puts "#{cost_code}: #{row.cost.amount} cents"
  end
  ```

  ```rust Rust
  // cargo add anthropic --features admin
  let client = Client::from_env()?;

  let params = CostListParams::builder()
      .starting_at(Timestamp::try_from("2026-12-01T00:00:00Z")?)
      .ending_at(Timestamp::try_from("2027-01-01T00:00:00Z")?)
      .add_group_by("tags.claude_apps[cost_code]")
      .limit(1000)
      .build();
  let mut rows = client
      .beta()
      .organization()
      .analytics()
      .cost()
      .list(params)
      .auto_pager();

  while let Some(row) = rows.try_next().await? {
      let tags = row.group.tags.unwrap_or_default();
      let cost_code = tags
          .get("claude_apps")
          .and_then(|values| values.get("cost_code")?.as_deref())
          .unwrap_or("none");
      println!("{cost_code}: {} cents", row.cost.amount);
  }
  ```
</CodeGroup>

The response has one row for each tag value that has usage or cost, plus one for usage with no value. A row’s `group` holds its value:

```json
{ "tags": { "claude_apps": { "cost_code": "CC-4410" } } }
```

Amounts are in cents. The guide to reports by project tag says [what amounts include and how to get every page](https://platform.claude.com/docs/en/manage-claude/usage-cost-analytics-api/projects-and-project-tags#request-the-report).

## Change what the report covers

Start from the same request, and change it as follows:

| To get | Change |
| ----- | ----- |
| The part of each value’s cost that comes from projects | Also group by `claude_project_id`. For each value, add up the rows that have a project ID. |
| Who has usage with no tag value | Group by `actor` in place of the tag, and add a [`claude_apps` filter](https://platform.claude.com/docs/en/manage-claude/usage-cost-analytics-api/projects-and-project-tags/rules-and-limits#chat-and-session-tags) with an empty value. In a URL, that’s `tags[claude_apps][cost_code][]=`. |

Before you change the range or add another dimension, check the [limits on grouping by `tags.claude_apps`](https://platform.claude.com/docs/en/manage-claude/usage-cost-analytics-api/projects-and-project-tags/rules-and-limits#limits-on-grouping-by-claude-apps).

## Considerations

The [considerations for a report by project tag](https://platform.claude.com/docs/en/manage-claude/usage-cost-analytics-api/projects-and-project-tags#considerations) apply here too. Also plan for the following:

* **Earlier usage:** Usage keeps its value if someone later changes the tag or moves the chat or session into or out of a project. [Some older usage](https://platform.claude.com/docs/en/manage-claude/usage-cost-analytics-api/projects-and-project-tags/rules-and-limits#which-usage-can-change-projects) is an exception after a move.
* **Cost with no value:** Some cost [has no tag value](https://platform.claude.com/docs/en/manage-claude/usage-cost-analytics-api/projects-and-project-tags/troubleshooting#claude-apps-value-is-null), even for a member who tags all their work.
* **Unknown values:** A value that [starts with `anthropic:unknown`](https://platform.claude.com/docs/en/manage-claude/usage-cost-analytics-api/projects-and-project-tags/troubleshooting#a-tag-value-starts-with-anthropic-unknown) isn’t one of the tag’s values.