---
title: Report usage and cost by project and project tag
url: https://platform.claude.com/docs/en/manage-claude/usage-cost-analytics-api/projects-and-project-tags
description: Track spend by project or cost code. Break down Claude Enterprise usage and cost by claude.ai project or by project tag.
featureMetadata:
  status: beta
  betaHeader: analytics-usage-cost-2026-08-24
---

Suppose each department pays for the work in its own claude.ai projects, and you need last month’s spend for each project and its cost code. A [Usage and Cost Analytics API](https://platform.claude.com/docs/en/manage-claude/usage-cost-analytics-api) report that’s grouped by project and project tag gives you both. A project tag is a label that your organization puts on a claude.ai project. It has a tag key, such as `cost_code`, and a value, such as `CC-4410`.

## When to use reports by project and project tag

Use reports by project and project tag when you:

* Charge the work in your projects back to a cost center, a client-matter number, or another code
* Want to know which projects cost the most
* Need the numbers for only one project or one code
* Load usage and cost for each project into your own systems

Use something else when you:

* Want totals or a CSV file without writing code: the [spend by project or tag](https://claude.ai/admin-settings/usage/projects) page in claude.ai, for the periods that it offers
* Want totals that include tags on chats and sessions, as the spend page’s totals do: [Include chat and session tags in a report](https://platform.claude.com/docs/en/manage-claude/usage-cost-analytics-api/projects-and-project-tags/chat-and-session-tags)
* Want to set a spend limit on each member: [Spend Limits API](https://platform.claude.com/docs/en/manage-claude/spend-limits-api)

These reports are only for Claude Enterprise organizations. In a Claude Console organization, break down cost by workspace with the [Usage and Cost Analytics API](https://platform.claude.com/docs/en/manage-claude/usage-cost-analytics-api).

## How reports by project and project tag work

You can group a report by project, by project tag, or by both. Grouped by both, it has one row for each combination of project and value that has usage or cost. For example, a month’s report can have these rows, shown with names in place of project IDs:

| Project | `cost_code` | Cost (USD) |
| ----- | ----- | ----- |
| Market analysis | `CC-4410` | $864 |
| `null` | `null` | $500 |
| Contract review | `CC-4410` | $300 |
| Office move | `null` | $150 |

A `null` marks usage that has no project or no value. Grouped by only `cost_code`, the same month has two rows: $1,164 USD for `CC-4410` and $650 USD for `null`.

Usage counts toward the value that its project had when the usage occurred, so setting, changing, or removing a project tag doesn’t move earlier usage. Only a project’s own tags count: usage outside a project has no tag value in these reports, even if its chat or session has a tag.

## Before you begin

You need the following:

* **Access to project tags:** [Track spend by cost code with project tags](https://support.claude.com/en/articles/18251257-track-spend-by-cost-code-with-project-tags) says who has access, how to set up tags, and which products record a project.
* **A tag key:** This is the tag’s name on the [tags page](https://claude.ai/admin-settings/tags) under **Organization settings** in claude.ai, in lowercase and with an underscore for each space. For example, for **Cost code**, use `cost_code`.
* **Tagged projects:** Set the tag on your projects in claude.ai or [through the Admin API](https://platform.claude.com/docs/en/manage-claude/project-tags#tag-a-project).
* **An Analytics API key with the `read:analytics` scope:** Your primary owner [turns on the Analytics API and creates the key](https://platform.claude.com/docs/en/manage-claude/analytics-api#get-access-to-the-claude-enterprise-analytics-api). A [parent organization’s key](https://platform.claude.com/docs/en/manage-claude/usage-cost-analytics-api/projects-and-project-tags/rules-and-limits#if-you-use-a-parent-organizations-key) can’t report by project tag.
* **The latest SDK or `ant` CLI, if you use one:** See [Client SDKs](https://platform.claude.com/docs/en/cli-sdks-libraries/overview#client-sdks) or [CLI installation](https://platform.claude.com/docs/en/cli-sdks-libraries/cli/quickstart#installation).

The sample reads the Analytics API key from the `ANTHROPIC_API_KEY` environment variable.

## Get a month’s cost by project and project tag

Get November’s cost by project and `cost_code` value, and match the project IDs to names.

### Request the report

Before you send the request, put your own tag key in place of `cost_code` wherever it appears, and keep `claude_project` as written. For another month, change both dates.

<CodeGroup>
  ```bash cURL
  curl -g "https://api.anthropic.com/v1/organizations/analytics/cost?\
  starting_at=2026-11-01T00:00:00Z&\
  ending_at=2026-12-01T00:00:00Z&\
  group_by[]=claude_project_id&\
  group_by[]=tags.claude_project[cost_code]&\
  limit=1000" \
    -H "anthropic-version: 2026-10-21" \
    -H "anthropic-beta: analytics-usage-cost-2026-08-24" \
    -H "x-api-key: $ANTHROPIC_API_KEY"
  ```

  ```bash CLI
  ant beta:organization:analytics:cost list \
    --starting-at 2026-11-01T00:00:00Z \
    --ending-at 2026-12-01T00:00:00Z \
    --group-by claude_project_id \
    --group-by 'tags.claude_project[cost_code]' \
    --limit 1000
  ```

  ```python Python
  client = anthropic.Anthropic()

  rows = client.beta.organization.analytics.cost.list(
      starting_at="2026-11-01T00:00:00Z",
      ending_at="2026-12-01T00:00:00Z",
      group_by=["claude_project_id", "tags.claude_project[cost_code]"],
      limit=1000,
  )

  for row in rows:
      tags = row.group.tags or {}
      cost_code = tags.get("claude_project", {}).get("cost_code")
      print(f"{row.group.claude_project_id}, {cost_code}: {row.cost.amount}")
  ```

  ```typescript TypeScript
  const client = new Anthropic();

  const rows = await client.beta.organization.analytics.cost.list({
    starting_at: "2026-11-01T00:00:00Z",
    ending_at: "2026-12-01T00:00:00Z",
    group_by: ["claude_project_id", "tags.claude_project[cost_code]"],
    limit: 1000
  });

  for await (const row of rows) {
    const costCode = row.group.tags?.claude_project?.cost_code;
    console.log(`${row.group.claude_project_id}, ${costCode}: ${row.cost.amount}`);
  }
  ```

  ```csharp C#
  using Anthropic.Models.Beta.Organization.Analytics.Cost;

  AnthropicClient client = new();

  var page = await client.Beta.Organization.Analytics.Cost.List(
      new()
      {
          StartingAt = DateTimeOffset.Parse("2026-11-01T00:00:00Z"),
          EndingAt = DateTimeOffset.Parse("2026-12-01T00:00:00Z"),
          GroupBy = [BetaAnalyticsCostGroupBy.ClaudeProjectID, "tags.claude_project[cost_code]"],
          Limit = 1000,
      }
  );

  await foreach (var row in page.Paginate())
  {
      var costCode = row.Group.Tags
          ?.GetValueOrDefault("claude_project")
          ?.GetValueOrDefault("cost_code");
      Console.WriteLine($"{row.Group.ClaudeProjectID}, {costCode}: {row.Cost.Amount}");
  }
  ```

  ```go Go
  client := anthropic.NewClient()

  rows := client.Beta.Organization.Analytics.Cost.ListAutoPaging(
  	context.Background(),
  	anthropic.BetaOrganizationAnalyticsCostListParams{
  		StartingAt: time.Date(2026, time.November, 1, 0, 0, 0, 0, time.UTC),
  		EndingAt:   anthropic.Time(time.Date(2026, time.December, 1, 0, 0, 0, 0, time.UTC)),
  		GroupBy: []anthropic.BetaAnalyticsCostGroupBy{
  			anthropic.BetaAnalyticsCostGroupByClaudeProjectID,
  			"tags.claude_project[cost_code]",
  		},
  		Limit: anthropic.Int(1000),
  	},
  )

  for rows.Next() {
  	row := rows.Current()
  	costCode := row.Group.Tags["claude_project"]["cost_code"]
  	fmt.Printf("%s, %s: %s\n", row.Group.ClaudeProjectID, costCode, row.Cost.Amount)
  }
  if err := rows.Err(); err != nil {
  	log.Fatal(err)
  }
  ```

  ```java Java
  import com.anthropic.models.beta.organization.analytics.cost.BetaAnalyticsCostGroupBy;
  import com.anthropic.models.beta.organization.analytics.cost.CostListParams;
  import java.time.OffsetDateTime;
  import java.util.Map;

  void main() {
      AnthropicClient client = AnthropicOkHttpClient.fromEnv();

      var params = CostListParams.builder()
          .startingAt(OffsetDateTime.parse("2026-11-01T00:00:00Z"))
          .endingAt(OffsetDateTime.parse("2026-12-01T00:00:00Z"))
          .addGroupBy(BetaAnalyticsCostGroupBy.CLAUDE_PROJECT_ID)
          .addGroupBy("tags.claude_project[cost_code]")
          .limit(1000)
          .build();
      var rows = client.beta().organization().analytics().cost().list(params);

      for (var row : rows.autoPager()) {
          var costCode = row.group().tags()
              .map(tags -> tags._additionalProperties().get("claude_project"))
              .map(project -> project.convert(Map.class))
              .map(project -> project.get("cost_code"))
              .orElse(null);
          var projectId = row.group().claudeProjectId().orElse(null);
          IO.println(projectId + ", " + costCode + ": " + row.cost().amount());
      }
  }
  ```

  ```php PHP
  $client = new Client();

  $rows = $client->beta->organization->analytics->cost->list(
      startingAt: new \DateTimeImmutable('2026-11-01T00:00:00Z'),
      endingAt: new \DateTimeImmutable('2026-12-01T00:00:00Z'),
      groupBy: ['claude_project_id', 'tags.claude_project[cost_code]'],
      limit: 1000,
  );

  foreach ($rows->pagingEachItem() as $row) {
      $costCode = $row->group->tags['claude_project']['cost_code'] ?? null;
      echo "{$row->group->claudeProjectID}, {$costCode}: {$row->cost->amount}\n";
  }
  ```

  ```ruby Ruby
  client = Anthropic::Client.new

  page = client.beta.organization.analytics.cost.list(
    starting_at: Time.utc(2026, 11, 1),
    ending_at: Time.utc(2026, 12, 1),
    group_by: [:claude_project_id, "tags.claude_project[cost_code]"],
    limit: 1000
  )

  page.auto_paging_each do |row|
    cost_code = row.group.tags&.dig(:claude_project, :cost_code)
    puts "#{row.group.claude_project_id}, #{cost_code}: #{row.cost.amount}"
  end
  ```
</CodeGroup>

The response’s `data` list holds the rows. The following is one row, with `group` abbreviated:

```json
{
  "starting_at": "2026-11-01T00:00:00Z",
  "ending_at": "2026-12-01T00:00:00Z",
  "group": {
    ...,
    "claude_project_id": "claude_proj_01KGp4eZNug9ri4kE35RSppq",
    ...,
    "tags": {
      "claude_project": {
        "cost_code": "CC-4410"
      }
    },
    ...
  },
  "cost": {
    "currency": "USD",
    "amount": "86400.000000",
    "list_amount": "96000.000000",
    "requests": 3120
  }
}
```

Amounts are decimal strings in cents, so `"86400.000000"` is $864.00 USD. Each row has two amounts:

* `amount` is the cost after discounts and before any credits. Use it to charge departments. It might not match your invoice.
* `list_amount` is the cost at list prices.

On a seat-based Enterprise plan, neither amount includes usage that seats cover.

The SDK and the `ant` CLI request every page for you. With cURL, request each page yourself. To get every row, send the same request again with `page` set to the response’s `next_page` value until its `has_more` is `false`.

### Match project IDs to names

Reports show projects as IDs, not names. To get the names of November’s projects, call the Claude Enterprise Analytics API endpoint that fits the ID, with the same Analytics API key. Send `starting_date=2026-11-01` and `ending_date=2026-12-01`, which is exclusive.

| ID starts with | Endpoint |
| ----- | ----- |
| `claude_proj_` | [Get Chat Project Usage](https://platform.claude.com/docs/en/api/beta/organization/analytics/apps/chat/projects/list) |
| `chan_`, for the [new projects experience](https://code.claude.com/docs/en/claude-projects) | [Get Project Usage](https://platform.claude.com/docs/en/api/beta/organization/analytics/projects/list) |

Both endpoints are paged, so send each request again with `page` set to `next_page` until `next_page` is `null`. The SDK and the `ant` CLI can do this for you.

Match each report row’s `claude_project_id` (java: `claudeProjectId`; php: `claudeProjectID`; csharp, go: `ClaudeProjectID`) to a `project_id` (java: `projectId`; php: `projectID`; csharp, go: `ProjectID`) in the response, and read its `project_name` (java, php: `projectName`; csharp, go: `ProjectName`). Either endpoint can leave [a project without a name](https://platform.claude.com/docs/en/manage-claude/usage-cost-analytics-api/projects-and-project-tags/troubleshooting#a-project-has-no-name).

## Check the result

Send the sample request again with both group-by values left out. It returns a single row that totals the whole range. Apart from rounding in the last few decimal places, the `amount` (csharp, go: `Amount`) values in all of the report’s rows, from every page, add up to that total. If they don’t, find out why [the rows don’t add up](https://platform.claude.com/docs/en/manage-claude/usage-cost-analytics-api/projects-and-project-tags/troubleshooting#if-the-rows-dont-add-up).

## Change what the report covers

Start from the same request, and change one part of it:

| To get | Change |
| ----- | ----- |
| One total for each value of the project tag | Leave out the `claude_project_id` group-by value. |
| One total for each project | Leave out the `tags.claude_project[cost_code]` group-by value. |
| Only the rows for one project or one code | Add a [project or project tag filter](https://platform.claude.com/docs/en/manage-claude/usage-cost-analytics-api/projects-and-project-tags/rules-and-limits#group-and-filter-parameters). |
| Separate rows for each day | Set `time_bucket_width` (java, php: `timeBucketWidth`; csharp, go: `TimeBucketWidth`) to `1d`. |
| Token usage | Send the same parameters to the [usage endpoint](https://platform.claude.com/docs/en/manage-claude/usage-cost-analytics-api#usage-endpoint). Its rows have `usage` (csharp, go: `Usage`) in place of `cost` (csharp, go: `Cost`). |

Like the sample request, each of these can cover up to 31 days. The [limits on grouping by project or project tag](https://platform.claude.com/docs/en/manage-claude/usage-cost-analytics-api/projects-and-project-tags/rules-and-limits#limits-on-grouping) cover shorter time buckets and other dimensions.

## Considerations

Before you charge costs back from these reports, plan for the following:

* **Cost with no project:** Reports list some cost under no project, such as part of each claude.ai Research run’s cost and most usage from before reporting by project was available to your organization. See [what rows with no project hold](https://platform.claude.com/docs/en/manage-claude/usage-cost-analytics-api/projects-and-project-tags/troubleshooting#rows-with-no-project-or-tag-value).
* **Project tag timing:** Tag a project before work starts in it. The project tags guide says [when reports show a project tag](https://platform.claude.com/docs/en/manage-claude/project-tags/rules-and-limits#when-reports-show-a-tag).
* **Past months:** A past month’s total for a project or tag value can change, even if its rows add up, and no fixed date marks it as final. Save each month’s report, and request the month again later to see whether [its rows changed](https://platform.claude.com/docs/en/manage-claude/usage-cost-analytics-api/projects-and-project-tags/troubleshooting#a-past-months-rows-changed).
* **Self-reported projects and tags:** People choose the project for their work and the tags on that project. Claude doesn’t check that the work belongs to the project or tag.
* **Upgraded projects:** Reports can list a project that was [upgraded to the new projects experience](https://platform.claude.com/docs/en/manage-claude/usage-cost-analytics-api/projects-and-project-tags/rules-and-limits#if-a-project-was-upgraded) under two IDs, so it can have two rows.

## Availability

Grouping by project and grouping by project tag are in beta and available only to Claude Enterprise organizations with access to project tags.

## More on reports by project and project tag

<CardGroup cols={2}>
  <Card title="Troubleshoot reports by project and project tag" icon="wrench" href="https://platform.claude.com/docs/en/manage-claude/usage-cost-analytics-api/projects-and-project-tags/troubleshooting">
    Match an error or an unexpected row to its cause
  </Card>
</CardGroup>

## Reference

<CardGroup cols={2}>
  <Card title="Rules and limits for reports by project and project tag" icon="list" href="https://platform.claude.com/docs/en/manage-claude/usage-cost-analytics-api/projects-and-project-tags/rules-and-limits">
    Look up group and filter parameters, limits, and special cases
  </Card>
</CardGroup>

## Related topics

<CardGroup cols={2}>
  <Card title="Classify Claude Enterprise usage and cost with project tags" icon="key" href="https://platform.claude.com/docs/en/manage-claude/project-tags">
    Set project tags from your own systems through the Admin API
  </Card>
</CardGroup>