---
title: Rules and limits for reports by project and project tag
url: https://platform.claude.com/docs/en/manage-claude/usage-cost-analytics-api/projects-and-project-tags/rules-and-limits
description: The parameters, limits, and rules for grouping and filtering usage and cost by project and project tag, including parent organizations and upgraded projects.
featureMetadata:
  status: beta
  betaHeader: analytics-usage-cost-2026-08-24
---

These rules and limits apply when you [report usage and cost by project and project tag](https://platform.claude.com/docs/en/manage-claude/usage-cost-analytics-api/projects-and-project-tags).

## Group and filter parameters

The [usage endpoint](https://platform.claude.com/docs/en/api/beta/organization/analytics/usage/list) and the [cost endpoint](https://platform.claude.com/docs/en/api/beta/organization/analytics/cost/list) both take these parameters.

<Warning>
  A project tag filter’s keys and values are part of the URL, so they can appear in request logs. See [how to keep a value out of the URL](https://platform.claude.com/docs/en/manage-claude/usage-cost-analytics-api/projects-and-project-tags/rules-and-limits#project-tag-filters-in-request-logs).
</Warning>

Put your own tag key and value in place of `cost_code` and `CC-4410`, and keep `claude_project` as written:

| To get | Send |
| ----- | ----- |
| One row for each project | `group_by[]=claude_project_id` |
| One row for each value of the tag | `group_by[]=tags.claude_project[cost_code]` |
| Only the projects that you name | `claude_project_ids[]=claude_proj_...` |
| Only usage that has that value for the tag | `tags[claude_project][cost_code][]=CC-4410` |

These rules apply to the forms in the table:

* **Tag forms:** The two differ. A group-by value starts with `tags.`, and a filter starts with `tags[`.
* **Project IDs:** Use a report row’s `claude_project_id` (java: `claudeProjectId`; php: `claudeProjectID`; csharp, go: `ClaudeProjectID`), or [find a project’s ID](https://platform.claude.com/docs/en/manage-claude/project-tags#find-a-projects-id) in the project tags guide. For an [upgraded project](https://platform.claude.com/docs/en/manage-claude/usage-cost-analytics-api/projects-and-project-tags/rules-and-limits#if-a-project-was-upgraded), add an entry for each of its IDs.
* **Special characters:** If a key or value has any, follow the [rules for keys and values](https://platform.claude.com/docs/en/manage-claude/usage-cost-analytics-api/projects-and-project-tags/rules-and-limits#project-tag-keys-and-values).
* **Brackets in cURL:** Use the `-g` option so that cURL sends them as written.

The table shows the forms for a URL. The SDK and the `ant` CLI put the same forms in the URL from these parameters:

* **Group by project or project tag:** `group_by` (cli: `--group-by`; java, php: `groupBy`; csharp, go: `GroupBy`) takes the text after `group_by[]=`.
* **Filter by project:** `claude_project_ids` (cli: `--claude-project-id`; java: `claudeProjectIds`; php: `claudeProjectIDs`; csharp: `ClaudeProjectIds`; go: `ClaudeProjectIDs`) takes the IDs.
* **Filter by project tag:** `tags` (cli: `--tags`; csharp, go: `Tags`) nests each key and its values under `claude_project` (java, php: `claudeProject`; csharp, go: `ClaudeProject`). In JSON, that’s `{"claude_project": {"cost_code": ["CC-4410"]}}`.

## Project tag filters in request logs

To keep a filter’s value out of the URL and request logs, group by the tag within the [limits on grouping](https://platform.claude.com/docs/en/manage-claude/usage-cost-analytics-api/projects-and-project-tags/rules-and-limits#limits-on-grouping) and use that value’s rows. Grouping still puts the tag’s key in the URL.

## Project tag keys and values

These rules apply to the keys and values in requests and in rows:

* **Case:** In a report request, values are case-sensitive, and keys aren’t.
* **Keys in rows:** Rows show a key as it’s stored, which can differ from the spelling that you sent. To read a value from a row in your code, use the key as it’s stored. If you have an Enterprise Admin API key with the `read:project_tags` scope, you can [list your tag keys](https://platform.claude.com/docs/en/manage-claude/project-tags#list-your-tag-keys) as they’re stored.
* **Filters with several values or keys:** Values for the same key combine with OR, and different keys combine with AND.
* **Values in a filter:** A request can filter by up to 20 tag values in total. A request with more returns a `400` error.
* **Special characters:** URL-encode a value that has spaces or other special characters, such as `+` or `&`. URL-encode a `+` or `=` in a key. Do this only in a URL that you write yourself. The SDK and the `ant` CLI encode values and keys for you.
* **Usage with no value for a tag:** To filter for it, add an empty entry: `tags[claude_project][cost_code][]=`. With the SDK or the `ant` CLI, pass an empty string as the value.
* **Keys that your organization hasn’t created:** In a filter, a value on such a key matches nothing, and an empty entry matches all usage.

## Limits on grouping by project or project tag

These limits apply to a request that groups by project, by project tag, or by both. They don’t apply to a request that only filters by project or project tag. For a report that includes chat and session tags, see [Limits on grouping by `tags.claude_apps`](https://platform.claude.com/docs/en/manage-claude/usage-cost-analytics-api/projects-and-project-tags/rules-and-limits#limits-on-grouping-by-claude-apps).

The limits depend on whether the request also groups by another dimension, such as `model`. Every dimension counts as another dimension except `claude_project_id`, project tags, `cost_type`, and `token_type`.

| [Other dimensions in `group_by[]`](https://platform.claude.com/docs/en/manage-claude/usage-cost-analytics-api#how-results-are-shaped) | `time_bucket_width` | Longest range | Project tags in `group_by[]` |
| ----- | ----- | ----- | ----- |
| None | `1d` or not set | 31 days | Up to 5 |
| None | `1h` | 3 days | Up to 1 |
| None | `1m` | 6 hours | Up to 1 |
| One or more, such as `model` | `1d` or not set | 3 days | Up to 5 |
| One or more | `1h` or `1m` | Not supported | Not supported |

These rules also apply:

* **The API’s limit of five dimensions in `group_by` (curl: `group_by[]`; java, php: `groupBy`; csharp, go: `GroupBy`):** `claude_project_id` counts toward it, and project tags don’t.
* **End of the range:** `ending_at` (java, php: `endingAt`; csharp, go: `EndingAt`) is required if the request sets `time_bucket_width` (java, php: `timeBucketWidth`; csharp, go: `TimeBucketWidth`) or has another dimension.
* **`rbac_group_id`:** You can’t also group by it or filter with `rbac_group_ids` (curl: `rbac_group_ids[]`; java: `rbacGroupIds`; php: `rbacGroupIDs`; csharp: `RbacGroupIds`; go: `RBACGroupIDs`).

A request that breaks a limit returns a `400` error.

## Parent organization keys

A [parent organization’s key](https://platform.claude.com/docs/en/manage-claude/usage-cost-analytics-api#report-across-a-parent-organization) reports across its child organizations. With that key, these rules apply:

* **Project tags:** A request that groups or filters by project tag returns a `400` error because each organization has its own tags. Use each child organization’s Analytics API key instead.
* **Projects:** Grouping by `claude_project_id` and filtering by `claude_project_ids` (curl: `claude_project_ids[]`; java: `claudeProjectIds`; php: `claudeProjectIDs`; csharp: `ClaudeProjectIds`; go: `ClaudeProjectIDs`) work if every organization that the request reads has access to project tags. Otherwise, the request returns a `400` error. To leave out an organization without access, list the others in `organization_ids` (curl: `organization_ids[]`; java: `organizationIds`; php: `organizationIDs`; csharp: `OrganizationIds`; go: `OrganizationIDs`).
* **Limits:** Grouping by `claude_project_id` is also limited to the first row of the [limits table](https://platform.claude.com/docs/en/manage-claude/usage-cost-analytics-api/projects-and-project-tags/rules-and-limits#limits-on-grouping).
* **Project names:** You can’t call [Get Chat Project Usage](https://platform.claude.com/docs/en/api/beta/organization/analytics/apps/chat/projects/list) or [Get Project Usage](https://platform.claude.com/docs/en/api/beta/organization/analytics/projects/list), so get names with each child organization’s Analytics API key.

## How usage is assigned to projects

Usage that’s assigned to a project when it occurs stays in that project. Some usage can have no project assigned when it occurs:

* Usage in some sessions, such as a Cowork session started on claude.ai or a chat in [Chat and Cowork unified](https://platform.claude.com/docs/en/manage-claude/analytics-api#how-metrics-are-defined). Chat and Cowork unified brings Cowork’s features into claude.ai chat.
* Usage from before a session was added to a project.

This unassigned usage stays in the rows with no project, unless it’s from before December 15, 2026 (UTC). Unassigned usage from before that date works this way:

* **Where it’s listed:** It can be listed under the project that its session had when the data was last calculated. This occurs only if that project’s ID starts with `claude_proj_`. Otherwise, it’s in the rows with no project.
* **How it can move:** A past month’s split by project can be calculated again. The usage can then move into a project for the first time, into another project, or into the rows with no project.
* **Its tag value:** After a move, its tag value becomes the one that its new project had when the usage occurred.

## Upgraded projects in reports

Upgrading a classic project, which bundles chats, creates a project with its own `chan_` ID. The classic project keeps its `claude_proj_` ID, so reports can list the project under both IDs. The project tags guide’s rules for [upgraded projects](https://platform.claude.com/docs/en/manage-claude/project-tags/project-ids#upgraded-projects) say when an upgrade copies tags and how to get the upgraded project’s ID.

In a report by project tag, an upgrade has these effects:

* **If the upgrade copied the classic project’s tags:** Both IDs’ usage is under the same tag value until a tag changes on one of them.
* **If it didn’t:** Usage under the `chan_` ID from before a tag is set on that ID has no tag value.

## Chat and session tags

To [include chat and session tags](https://platform.claude.com/docs/en/manage-claude/usage-cost-analytics-api/projects-and-project-tags/chat-and-session-tags), put `claude_apps` in place of `claude_project` when you [group or filter by a tag](https://platform.claude.com/docs/en/manage-claude/usage-cost-analytics-api/projects-and-project-tags/rules-and-limits#group-and-filter-parameters). For example, a filter in a URL is `tags[claude_apps][cost_code][]=CC-4410`. With the SDK or the `ant` CLI, the `tags` (cli: `--tags`; csharp, go: `Tags`) filter nests each key and its values under `claude_apps` (java, php: `claudeApps`; csharp, go: `ClaudeApps`).

The rules for [request logs](https://platform.claude.com/docs/en/manage-claude/usage-cost-analytics-api/projects-and-project-tags/rules-and-limits#project-tag-filters-in-request-logs), [keys and values](https://platform.claude.com/docs/en/manage-claude/usage-cost-analytics-api/projects-and-project-tags/rules-and-limits#project-tag-keys-and-values), and [parent organization keys](https://platform.claude.com/docs/en/manage-claude/usage-cost-analytics-api/projects-and-project-tags/rules-and-limits#if-you-use-a-parent-organizations-key) apply to these tags too.

Members can add a tag to chats and sessions if its `allow_on_chats_and_sessions` (java, php: `allowOnChatsAndSessions`; csharp, go: `AllowOnChatsAndSessions`) is `true` in [List Project Tag Keys](https://platform.claude.com/docs/en/api/beta/organization/apps/project_tag_keys/list). That request takes an Enterprise Admin API key with the `read:project_tags` scope.

### Limits on grouping by `tags.claude_apps`

`tags.claude_apps[<key>]` has the [limits on grouping by project tag](https://platform.claude.com/docs/en/manage-claude/usage-cost-analytics-api/projects-and-project-tags/rules-and-limits#limits-on-grouping), with these differences:

* **With `claude_project_id`:** `time_bucket_width` (java, php: `timeBucketWidth`; csharp, go: `TimeBucketWidth`) must be `1d` or not set.
* **With any other tag, project tags included:** The limits for grouping with another dimension apply, so the longest range is 3 days. Both kinds of tag count toward the limit of five tags, and neither counts toward the limit of five dimensions.